---
title: Start building with Claude
url: https://platform.claude.com/docs/en/home
description: Build with Claude models through the Messages API or Claude Managed Agents.
---

<HomePage>
  # Start building with Claude

  Claude Platform gives you programmatic access to the same Claude models used in claude.ai and Claude Code.

  <HomeQuickChip primary icon="Play" href="https://platform.claude.com/docs/en/get-started">
    Quickstart
  </HomeQuickChip>

  <HomeQuickChip icon="Key" href="https://platform.claude.com/keys/api-keys">
    Get API key
  </HomeQuickChip>

  <HomePrompt icon="Agent" title="Automate work" short="Automate" project="/claude-api in this project, add an agent that triages our support queue nightly. Ask me what you need to know first." fresh="/claude-api build an agent that triages our support queue nightly. Start a new project for it." explain="Explain how I’d use the Claude API to build an agent that triages our support queue nightly" />

  <HomePrompt icon="Chat" title="Build chat tools" short="Chat" project="/claude-api in this project, add a support chatbot over our help-center docs. Ask me what you need to know first." fresh="/claude-api build a support chatbot over our help-center docs. Start a new project for it." explain="Explain how I’d use the Claude API to build a support chatbot over our help-center docs" />

  <HomePrompt icon="CodeBrackets" title="Extract data" short="Extract" project="/claude-api in this project, add a service that turns uploaded invoices into structured JSON. Ask me what you need to know first." fresh="/claude-api build a service that turns uploaded invoices into structured JSON. Start a new project for it." explain="Explain how I’d use the Claude API to build a service that turns uploaded invoices into structured JSON" />

  <HomePrompt icon="Edit" title="Generate content" short="Generate" project="/claude-api in this project, add a tool that generates on-brand email copy from briefs. Ask me what you need to know first." fresh="/claude-api build a tool that generates on-brand email copy from briefs. Start a new project for it." explain="Explain how I’d use the Claude API to build a tool that generates on-brand email copy from briefs" />

  ## Explore Claude models

  If you’re unsure which model to use, start with [Claude Opus 5.6](https://platform.claude.com/docs/en/models/opus-5-6/overview) for most workloads. Use [Claude Fable 5.2](https://platform.claude.com/docs/en/models/fable-5-2/overview) for demanding reasoning and long-horizon agentic work, or when your evals on Claude Opus 5.6 at higher effort still fall short. All current models support text and image input, text output, multilingual capabilities, and tool use. If your organization uses zero data retention, check the [data retention requirements](https://platform.claude.com/docs/en/manage-claude/api-and-data-retention#model-specific-data-retention-requirements) before you choose Claude Opus 5.6 or Claude Fable 5.2.

  * [Claude Fable 5.2](https://platform.claude.com/docs/en/models/fable-5-2/overview) (`claude-fable-5-2`) — Most capable — *For demanding reasoning and long-horizon agentic work* — $8 / input MTok, $40 / output MTok
  * [Claude Opus 5.6](https://platform.claude.com/docs/en/models/opus-5-6/overview) (`claude-opus-5-6`) — Complex projects — *For long-running agentic coding and knowledge work* — $4 / input MTok, $20 / output MTok
  * [Claude Sonnet 5.6](https://platform.claude.com/docs/en/models/sonnet-5-6/overview) (`claude-sonnet-5-6`) — Everyday tasks — *The best combination of speed and intelligence* — $2 / input MTok, $10 / output MTok
  * [Claude Haiku 5.5](https://platform.claude.com/docs/en/models/haiku-5-5/overview) (`claude-haiku-5-5`) — Fastest — *For high-volume, latency-sensitive tasks* — From $0.10 / input MTok, From $0.50 / output MTok

  [Compare models](https://platform.claude.com/docs/en/models/overview)

  ## Choose how you build

  Run your own agent loop on the [Messages API](https://platform.claude.com/docs/en/build-with-claude/working-with-messages), or let [Claude Managed Agents](https://platform.claude.com/docs/en/managed-agents/overview) run the loop, tools, and sandbox for you.

  |  | Messages API | Claude Managed Agents |
  | ----- | ----- | ----- |
  | What it is | Direct access to Claude models | A prebuilt agent harness that runs on managed infrastructure |
  | Best for | Single-turn responses and low-level control | Complex, long-running agents |
  | Agent loop | You write the tool loop | Anthropic runs the tool loop and multiagent orchestration |
  | State | You manage the conversation history | Sessions keep history and files for you |
  | Sandbox | Bring your own | Linux container [hosted by Anthropic](https://platform.claude.com/docs/en/managed-agents/environments), or a [self-hosted sandbox](https://platform.claude.com/docs/en/managed-agents/self-hosted-sandboxes) |

  [Messages API quickstart](https://platform.claude.com/docs/en/get-started), [Managed Agents quickstart](https://platform.claude.com/docs/en/managed-agents/quickstart)

  ## Install an SDK

  Anthropic offers [client SDKs](https://platform.claude.com/docs/en/cli-sdks-libraries/overview) in many popular languages, with built-in streaming, retries, and error handling.

  ### Python

  * [Python SDK docs](https://platform.claude.com/docs/en/cli-sdks-libraries/sdks/python)
  * [PyPI](https://pypi.org/project/anthropic/)

  ```bash
  pip install anthropic
  ```

  ```python Python
  import anthropic

  client = anthropic.Anthropic()
  message = client.messages.create(
      model="claude-opus-5-6",
      max_tokens=1024,
      messages=[{"role": "user", "content": "Hello, Claude"}],
  )
  print(message.content)
  ```

  ### TypeScript

  * [TypeScript SDK docs](https://platform.claude.com/docs/en/cli-sdks-libraries/sdks/typescript)
  * [npm](https://www.npmjs.com/package/@anthropic-ai/sdk)

  ```bash
  npm install @anthropic-ai/sdk
  ```

  ```typescript TypeScript
  import Anthropic from "@anthropic-ai/sdk";

  const client = new Anthropic();
  const message = await client.messages.create({
    model: "claude-opus-5-6",
    max_tokens: 1024,
    messages: [{ role: "user", content: "Hello, Claude" }]
  });
  console.log(message.content);
  ```

  ### C\#

  * [C# SDK docs](https://platform.claude.com/docs/en/cli-sdks-libraries/sdks/csharp)
  * [NuGet](https://www.nuget.org/packages/Anthropic)

  ```bash
  dotnet add package Anthropic
  ```

  ```csharp C#
  using Anthropic;
  using Anthropic.Models.Messages;

  var client = new AnthropicClient();
  var message = await client.Messages.Create(new()
  {
      Model = Model.ClaudeOpus5_6,
      MaxTokens = 1024,
      Messages = [new UserMessageParam { Content = "Hello, Claude" }]
  });
  Console.WriteLine(message);
  ```

  ### Go

  * [Go SDK docs](https://platform.claude.com/docs/en/cli-sdks-libraries/sdks/go)
  * [pkg.go.dev](https://pkg.go.dev/github.com/anthropics/anthropic-sdk-go/v2)

  ```bash
  go get github.com/anthropics/anthropic-sdk-go/v2
  ```

  ```go Go
  package main

  import (
  	"context"
  	"fmt"
  	"log"

  	"github.com/anthropics/anthropic-sdk-go/v2"
  )

  func main() {
  	client := anthropic.NewClient()
  	hello := anthropic.NewTextBlock("Hello, Claude")
  	params := anthropic.MessageNewParams{
  		Model:     anthropic.ModelClaudeOpus5_6,
  		MaxTokens: 1024,
  		Messages:  []anthropic.MessageParam{anthropic.NewUserMessage(hello)},
  	}
  	message, err := client.Messages.New(context.TODO(), params)
  	if err != nil {
  		log.Fatal(err)
  	}
  	fmt.Println(message.Content)
  }
  ```

  ### Java

  * [Java SDK docs](https://platform.claude.com/docs/en/cli-sdks-libraries/sdks/java)
  * [Maven Central](https://central.sonatype.com/artifact/com.anthropic/anthropic-java)

  ```kotlin
  implementation("com.anthropic:anthropic-java:3.27.0")
  ```

  ```java Java
  import com.anthropic.client.okhttp.AnthropicOkHttpClient;
  import com.anthropic.models.messages.MessageCreateParams;
  import com.anthropic.models.messages.Model;

  static void main() {
      var client = AnthropicOkHttpClient.fromEnv();
      var message = client.messages().create(MessageCreateParams.builder()
          .model(Model.CLAUDE_OPUS_5_6)
          .maxTokens(1024)
          .addUserMessage("Hello, Claude")
          .build());
      IO.println(message.content());
  }
  ```

  ### PHP

  * [PHP SDK docs](https://platform.claude.com/docs/en/cli-sdks-libraries/sdks/php)
  * [Packagist](https://packagist.org/packages/anthropic-ai/sdk)

  ```bash
  composer require "anthropic-ai/sdk" "guzzlehttp/guzzle:^7"
  ```

  ```php PHP
  <?php

  require 'vendor/autoload.php';

  use Anthropic\Client;
  use Anthropic\Messages\Model;

  $client = new Client();
  $message = $client->messages->create(
      model: Model::CLAUDE_OPUS_5_6,
      maxTokens: 1024,
      messages: [['role' => 'user', 'content' => 'Hello, Claude']],
  );
  print_r($message->content);
  ```

  ### Ruby

  * [Ruby SDK docs](https://platform.claude.com/docs/en/cli-sdks-libraries/sdks/ruby)
  * [RubyGems](https://rubygems.org/gems/anthropic)

  ```bash
  bundle add anthropic
  ```

  ```ruby Ruby
  require "anthropic"

  client = Anthropic::Client.new
  message = client.messages.create(
    model: Anthropic::Model::CLAUDE_OPUS_5_6,
    max_tokens: 1024,
    messages: [{ role: "user", content: "Hello, Claude" }]
  )
  puts(message.content)
  ```

  ### Rust (beta)

  * [Rust SDK docs](https://platform.claude.com/docs/en/cli-sdks-libraries/sdks/rust)
  * [crates.io](https://crates.io/crates/anthropic)

  ```bash
  cargo add anthropic
  cargo add tokio --features macros,rt-multi-thread
  ```

  ```rust Rust
  use anthropic::{
      Client,
      types::messages::{MessageCreateParams, MessageParam, Model},
  };

  #[tokio::main]
  async fn main() -> anthropic::Result<()> {
      let client = Client::from_env()?;
      let params = MessageCreateParams::builder()
          .model(Model::ClaudeOpus5_6)
          .max_tokens(1024)
          .messages([MessageParam::user("Hello, Claude")])
          .build();
      let message = client.messages().create(params).await?;
      println!("{}", message.text());
      Ok(())
  }
  ```

  ### CLI

  * [CLI docs](https://platform.claude.com/docs/en/cli-sdks-libraries/cli/quickstart)
  * [Releases](https://github.com/anthropics/anthropic-cli/releases)

  ```bash
  curl -fsSL https://platform.claude.com/install/ant.sh | sh
  ```

  ```bash CLI
  ant messages create \
    --model claude-opus-5-6 \
    --max-tokens 1024 \
    --message '{role: user, content: "Hello, Claude"}'
  ```

  ### cURL

  * [API reference](https://platform.claude.com/docs/en/api/overview)

  ```bash cURL
  curl https://api.anthropic.com/v1/messages \
    -H "Authorization: Bearer $(ant auth print-credentials --access-token)" \
    -H "anthropic-version: 2026-10-21" \
    -H "content-type: application/json" \
    -d '{
      "model": "claude-opus-5-6",
      "max_tokens": 1024,
      "messages": [{"role": "user", "content": "Hello, Claude"}]
    }'
  ```

  ## Explore features

  Connect Claude to your tools and data, and control how it responds. See the [features overview](https://platform.claude.com/docs/en/build-with-claude/overview) for the full list.

  <HomeFeatures>
    <HomeFeature title="Custom tools" href="https://platform.claude.com/docs/en/agents-and-tools/tool-use/define-tools" art="custom-tools">
      Claude asks to call them; your code runs them and returns the result.
    </HomeFeature>

    <HomeFeature title="Structured outputs" href="https://platform.claude.com/docs/en/build-with-claude/structured-outputs" art="structured-outputs">
      Makes Claude’s response follow a JSON schema that you give.
    </HomeFeature>

    <HomeFeature title="Effort" href="https://platform.claude.com/docs/en/build-with-claude/effort" art="effort">
      Controls how many tokens Claude spends on a response, trading thoroughness for token efficiency.
    </HomeFeature>

    <HomeFeature title="Vision" href="https://platform.claude.com/docs/en/build-with-claude/vision" art="vision">
      Claude can read and analyze images that you send to it.
    </HomeFeature>

    <HomeFeature title="MCP connector" href="https://platform.claude.com/docs/en/agents-and-tools/mcp-connector" art="mcp-connector">
      Connect Claude to remote MCP servers so it can call their tools, without running your own MCP client.
    </HomeFeature>

    <HomeFeature tile title="Streaming" href="https://platform.claude.com/docs/en/build-with-claude/streaming" art="streaming" />

    <HomeFeature tile title="Computer use" href="https://platform.claude.com/docs/en/agents-and-tools/tool-use/computer-use-tool" art="computer-use" />

    <HomeFeature tile title="Fast mode" href="https://platform.claude.com/docs/en/build-with-claude/fast-mode" art="fast-mode" />

    <HomeFeature tile title="Prompt caching" href="https://platform.claude.com/docs/en/build-with-claude/prompt-caching" art="prompt-caching" />
  </HomeFeatures>

  ## Use Claude on your cloud

  Keep the account and billing you already have.

  * [Amazon Bedrock](https://platform.claude.com/docs/en/build-with-claude/claude-in-amazon-bedrock): Operated by AWS, inside the AWS security boundary.
  * [Claude Platform on AWS](https://platform.claude.com/docs/en/build-with-claude/claude-platform-on-aws): Operated by Anthropic and billed through AWS Marketplace.
  * [Claude Models on Google Cloud](https://platform.claude.com/docs/en/build-with-claude/claude-models-on-google-cloud/overview): Operated by Anthropic or Google and billed through Google Cloud.
  * [Microsoft Foundry](https://platform.claude.com/docs/en/build-with-claude/claude-in-microsoft-foundry): Azure-native endpoints, billed through the Azure Marketplace.

  ## Get started

  1. **Make your first API call:** Set up your environment, install an SDK, and send your first message to Claude. [Go to the quickstart](https://platform.claude.com/docs/en/get-started)
  2. **Choose how to authenticate:** Pick a credential by where your code runs. On your own machine, sign in with the CLI. In CI or on a server with an identity provider, use Workload Identity Federation. Use a Developer API key where neither works, such as with a tool that needs a key. [Read the authentication guide](https://platform.claude.com/docs/en/manage-claude/authentication)
  3. **Understand the Messages API:** Learn the core request and response structure, including multi-turn conversations, system prompts, and stop reasons. [Read the Messages API guide](https://platform.claude.com/docs/en/build-with-claude/working-with-messages)
  4. **Choose the right model:** Compare Claude models by capability and cost to pick the best fit for your use case. [See the models overview](https://platform.claude.com/docs/en/models/overview)
  5. **Explore features and tools:** Discover what Claude can do: thinking, web search, file handling, structured outputs, and more. [Browse the features overview](https://platform.claude.com/docs/en/build-with-claude/overview)

  ## What’s new

  * January 7, 2027: [Sensitive actions blocked for API keys by default](https://platform.claude.com/docs/en/release-notes/overview#sensitive-actions-by-api-key) — By default, API keys can no longer perform sensitive actions, such as inviting members, in a Claude Console organization.
  * January 7, 2027: [Manage admins with the Admin API](https://platform.claude.com/docs/en/release-notes/overview#admin-api-manage-admins) — The Admin API can now manage admins in most Claude Console organizations.
  * January 7, 2027: [Git-synced updates to member-owned plugins can wait for their content scan](https://platform.claude.com/docs/en/release-notes/overview#plugins-api-member-synced-updates-wait-for-scan) — Git-synced updates to member-owned plugins can now wait for their content scan while the member keeps the version they have.
  * January 5, 2027: [Claude Opus 5.6 and Claude Fable with App Attest](https://platform.claude.com/docs/en/release-notes/overview#app-attest-opus-and-fable) — iOS and macOS apps that use App Attest can now call Claude Opus 5.6 and Claude Fable models.
  * January 5, 2027: [Compliance API withholds some members' saved instructions](https://platform.claude.com/docs/en/release-notes/overview#compliance-api-withheld-instructions) — The Compliance API’s user preferences endpoint, which is in beta, now withholds some members’ saved instructions.

  [Release notes](https://platform.claude.com/docs/en/release-notes/overview)

  ## Additional resources

  * [Claude Cookbook](https://platform.claude.com/cookbook): Code samples and patterns
  * [Starter apps](https://github.com/anthropics/claude-quickstarts): Deployable projects to build on
  * [Courses](https://academy.claude.com/courses): Interactive courses to master Claude
  * [Claude Code](https://code.claude.com/docs): An agentic coding assistant

  ## Next steps

  * [Quickstart](https://platform.claude.com/docs/en/get-started): Make your first API call to Claude.
  * [Features overview](https://platform.claude.com/docs/en/build-with-claude/overview): Explore Claude’s advanced features and capabilities.
  * [API reference](https://platform.claude.com/docs/en/api/overview): Look up endpoints, headers, and rate limits.
  * [Pricing](https://platform.claude.com/docs/en/about-claude/pricing): See prices for models and features.
</HomePage>
