---
title: Get started with Claude
url: https://platform.claude.com/docs/en/get-started
description: Make your first call to the Claude API from your terminal or your own code.
---

By the end of this quickstart, you’ll have sent Claude a question and gotten its answer. You create a Claude Console account and sign in with the `ant` CLI or create an API key. Then, you make one request with cURL, the `ant` CLI, or a short program that uses an Anthropic SDK.

## Before you begin

<Steps continues>
  <Step title="Create a Claude Console account">
    [Sign up](https://platform.claude.com/) for a Claude Console account, or sign in to the one you have.
  </Step>

  <Step title="Choose how to authenticate">
    Signing in with the CLI is recommended for local development.

    For code that runs in CI or on a server with an identity provider, set up [Workload Identity Federation](https://platform.claude.com/docs/en/manage-claude/workload-identity-federation) instead. For other ways to authenticate, see [Authentication](https://platform.claude.com/docs/en/manage-claude/authentication).

    Follow the steps for one of the following options.
  </Step>
</Steps>

**CLI**

<Steps continued>
  <Step title="Install the CLI" stepNumber={3}>
    <Tabs noDeepLinks>
      <Tab title="curl (macOS, Linux, WSL)">
        ```bash
        curl -fsSL https://platform.claude.com/install/ant.sh | sh
        ```
      </Tab>

      <Tab title="Homebrew (macOS)">
        ```bash
        brew install anthropics/tap/ant
        ```
      </Tab>

      <Tab title="go install">
        You can also install the CLI from source with `go install`, which requires Go 1.26.11 or later.

        ```bash
        go install github.com/anthropics/anthropic-cli/v2/cmd/ant@latest
        ```

        `go install` places the binary in `$(go env GOPATH)/bin`. Add that directory to your `PATH` if it isn’t already there:

        ```bash
        export PATH="$PATH:$(go env GOPATH)/bin"
        ```
      </Tab>
    </Tabs>

    On Windows, you can install the CLI inside [Windows Subsystem for Linux (WSL)](https://learn.microsoft.com/windows/wsl/install) with the curl command. If you sign in with the CLI inside WSL, also run your code there so that it finds your sign-in.
  </Step>

  <Step title="Sign in" stepNumber={4}>
    ```bash CLI
    ant auth login
    ```

    Your browser opens. The first time you sign in, select an organization if you belong to more than one, and then a workspace.

    After you sign in, the SDK and the CLI use your credentials automatically unless `ANTHROPIC_API_KEY` is set (see [Which credential is used](https://platform.claude.com/docs/en/manage-claude/authentication#which-credential-is-used)).
  </Step>
</Steps>

**API key**

<Steps continued>
  <Step title="Create an API key" stepNumber={3}>
    Create an API key by following the steps in [Get your Claude API key](https://platform.claude.com/docs/en/get-api-key#create-an-api-key).
  </Step>

  <Step title="Set the environment variable" stepNumber={4}>
    Set the key as an environment variable for your current shell session:

    ```bash
    export ANTHROPIC_API_KEY="sk-ant-..."
    ```

    The SDK and the CLI read `ANTHROPIC_API_KEY` automatically. To set it for every new shell or on Windows, see [API key](https://platform.claude.com/docs/en/cli-sdks-libraries/cli/authentication#api-key) on the CLI authentication options page.
  </Step>
</Steps>

## Call the API

<Tabs>
  <Tab title="cURL">
    <Steps>
      <Step title="Make your first API call" stepNumber={5}>
        **CLI**

        Send a `POST` request to the Messages API, with [the access token from your CLI sign-in](https://platform.claude.com/docs/en/cli-sdks-libraries/cli/scripting#authenticate-curl-requests-with-cli-credentials) as a bearer token:

        ```bash cURL
        curl https://api.anthropic.com/v1/messages \
          -H "content-type: application/json" \
          -H "Authorization: Bearer $(ant auth print-credentials --access-token)" \
          -H "anthropic-version: 2026-10-21" \
          -d '{
            "model": "claude-opus-5-6",
            "max_tokens": 1000,
            "messages": [
              {
                "role": "user",
                "content": "What should I search for to find the latest developments in renewable energy?"
              }
            ]
          }'
        ```

        **API key**

        Send a `POST` request to the Messages API:

        ```bash cURL
        curl https://api.anthropic.com/v1/messages \
          -H "content-type: application/json" \
          -H "x-api-key: $ANTHROPIC_API_KEY" \
          -H "anthropic-version: 2026-10-21" \
          -d '{
            "model": "claude-opus-5-6",
            "max_tokens": 1000,
            "messages": [
              {
                "role": "user",
                "content": "What should I search for to find the latest developments in renewable energy?"
              }
            ]
          }'
        ```

        Claude returns a JSON response containing the assistant’s message:

        ```json Output
        {
          "model": "claude-opus-5-6",
          "id": "msg_013mHbppMPd2PrVJzGMZPt2D",
          "type": "message",
          "role": "assistant",
          "content": [
            {
              "type": "text",
              "text": "Here are some effective search strategies to find the latest developments in renewable energy:\n\n## General Search Terms\n- \"Renewable energy news 2025\"\n- ..."
            }
          ],
          "stop_reason": "end_turn",
          "stop_sequence": null,
          "stop_details": null,
          "usage": {
            "input_tokens": 21,
            "output_tokens": 305
          }
        }
        ```
      </Step>
    </Steps>
  </Tab>

  <Tab title="CLI">
    <Steps>
      <Step title="Make your first API call" stepNumber={5}>
        **API key**

        If you chose API key earlier, install the CLI first:

        <Tabs noDeepLinks>
          <Tab title="curl (macOS, Linux, WSL)">
            ```bash
            curl -fsSL https://platform.claude.com/install/ant.sh | sh
            ```
          </Tab>

          <Tab title="Homebrew (macOS)">
            ```bash
            brew install anthropics/tap/ant
            ```
          </Tab>

          <Tab title="go install">
            You can also install the CLI from source with `go install`, which requires Go 1.26.11 or later.

            ```bash
            go install github.com/anthropics/anthropic-cli/v2/cmd/ant@latest
            ```

            `go install` places the binary in `$(go env GOPATH)/bin`. Add that directory to your `PATH` if it isn’t already there:

            ```bash
            export PATH="$PATH:$(go env GOPATH)/bin"
            ```
          </Tab>
        </Tabs>

        On Windows, you can install the CLI inside [Windows Subsystem for Linux (WSL)](https://learn.microsoft.com/windows/wsl/install) with the curl command. If you sign in with the CLI inside WSL, also run your code there so that it finds your sign-in.

        Run `ant messages create` from your terminal:

        ```bash CLI
        ant messages create \
          --model claude-opus-5-6 \
          --max-tokens 1000 \
          --message '{
            role: user,
            content: "What should I search for to find the latest developments in renewable energy?"
          }'
        ```

        The CLI prints the JSON response:

        ```json Output
        {
          "model": "claude-opus-5-6",
          "id": "msg_01N1ycuCkM5Mzd7WhTU4fwST",
          "type": "message",
          "role": "assistant",
          "content": [
            {
              "type": "text",
              "text": "Here are some effective search strategies to find the latest developments in renewable energy:\n\n## General Search Terms\n- \"Renewable energy news 2025\"\n- ..."
            }
          ],
          "stop_reason": "end_turn",
          "stop_sequence": null,
          "stop_details": null,
          "usage": { "input_tokens": 21, "output_tokens": 305 }
        }
        ```
      </Step>
    </Steps>
  </Tab>

  <Tab title="Python">
    <Steps>
      <Step title="Create a project and install the SDK" stepNumber={5}>
        ```bash
        mkdir claude-quickstart && cd claude-quickstart
        python3 -m venv .venv && source .venv/bin/activate
        pip install anthropic
        ```
      </Step>

      <Step title="Create your code" stepNumber={6}>
        Create a file called `quickstart.py`:

        ```python Python
        import anthropic

        client = anthropic.Anthropic()

        message = client.messages.create(
            model="claude-opus-5-6",
            max_tokens=1000,
            messages=[
                {
                    "role": "user",
                    "content": "What should I search for to find the latest developments in renewable energy?",
                }
            ],
        )

        for block in message.content:
            if block.type == "text":
                print(block.text)
        ```
      </Step>

      <Step title="Run your code" stepNumber={7}>
        ```bash
        python quickstart.py
        ```

        ```text Output wrap
        Here are some effective search strategies to find the latest developments in renewable energy:

        ## General Search Terms
        - "Renewable energy news 2025"
        - ...
        ```
      </Step>
    </Steps>
  </Tab>

  <Tab title="TypeScript">
    <Steps>
      <Step title="Create a project and install the SDK" stepNumber={5}>
        ```bash
        mkdir claude-quickstart && cd claude-quickstart
        npm init -y
        npm pkg set type=module
        npm install @anthropic-ai/sdk
        ```
      </Step>

      <Step title="Create your code" stepNumber={6}>
        Create a file called `quickstart.ts`:

        ```typescript TypeScript
        import Anthropic from "@anthropic-ai/sdk";

        const client = new Anthropic();

        const message = await client.messages.create({
          model: "claude-opus-5-6",
          max_tokens: 1000,
          messages: [
            {
              role: "user",
              content: "What should I search for to find the latest developments in renewable energy?"
            }
          ]
        });

        for (const block of message.content) {
          if (block.type === "text") {
            console.log(block.text);
          }
        }
        ```
      </Step>

      <Step title="Run your code" stepNumber={7}>
        ```bash
        npx tsx quickstart.ts
        ```

        ```text Output wrap
        Here are some effective search strategies to find the latest developments in renewable energy:

        ## General Search Terms
        - "Renewable energy news 2025"
        - ...
        ```
      </Step>
    </Steps>
  </Tab>

  <Tab title="C#">
    <Steps>
      <Step title="Create a project and install the SDK" stepNumber={5}>
        Create a new console project and add the Anthropic package:

        ```bash
        dotnet new console -n ClaudeQuickstart
        cd ClaudeQuickstart
        dotnet add package Anthropic
        ```
      </Step>

      <Step title="Create your code" stepNumber={6}>
        Replace the contents of `Program.cs`:

        ```csharp C#
        using Anthropic;
        using Anthropic.Models.Messages;

        var client = new AnthropicClient();

        var message = await client.Messages.Create(new MessageCreateParams
        {
            Model = Model.ClaudeOpus5_6,
            MaxTokens = 1000,
            Messages =
            [
                new UserMessageParam
                {
                    Content = "What should I search for to find the latest developments in renewable energy?",
                },
            ],
        });

        foreach (var block in message.Content)
        {
            if (block.TryPickText(out var textBlock))
            {
                Console.WriteLine(textBlock.Text);
            }
        }
        ```
      </Step>

      <Step title="Run your code" stepNumber={7}>
        ```bash
        dotnet run
        ```

        ```text Output wrap
        Here are some effective search strategies to find the latest developments in renewable energy:

        ## General Search Terms
        - "Renewable energy news 2025"
        - ...
        ```
      </Step>
    </Steps>
  </Tab>

  <Tab title="Go">
    <Steps>
      <Step title="Create a project and install the SDK" stepNumber={5}>
        Create a new module and add the Anthropic SDK:

        ```bash
        mkdir claude-quickstart && cd claude-quickstart
        go mod init claude-quickstart
        go get github.com/anthropics/anthropic-sdk-go/v2
        ```
      </Step>

      <Step title="Create your code" stepNumber={6}>
        Create a file called `main.go`:

        ```go Go
        package main

        import (
        	"context"
        	"fmt"
        	"log"

        	"github.com/anthropics/anthropic-sdk-go/v2"
        )

        func main() {
        	client := anthropic.NewClient()

        	message, err := client.Messages.New(context.Background(), anthropic.MessageNewParams{
        		Model:     anthropic.ModelClaudeOpus5_6,
        		MaxTokens: 1000,
        		Messages: []anthropic.MessageParam{
        			anthropic.NewUserMessage(anthropic.NewTextBlock("What should I search for to find the latest developments in renewable energy?")),
        		},
        	})
        	if err != nil {
        		log.Fatal(err)
        	}

        	for _, block := range message.Content {
        		if textBlock, ok := block.AsAny().(anthropic.TextBlock); ok {
        			fmt.Println(textBlock.Text)
        		}
        	}
        }
        ```
      </Step>

      <Step title="Run your code" stepNumber={7}>
        ```bash
        go run .
        ```

        ```text Output wrap
        Here are some effective search strategies to find the latest developments in renewable energy:

        ## General Search Terms
        - "Renewable energy news 2025"
        - ...
        ```
      </Step>
    </Steps>
  </Tab>

  <Tab title="Java">
    <Steps>
      <Step title="Set up your project" stepNumber={5}>
        You need a JDK (25 or later) and either [Gradle](https://gradle.org/install/) or [Maven](https://maven.apache.org/install.html) on your `PATH`. Create a directory for your project with a Java source directory inside it:

        ```bash
        mkdir -p claude-quickstart/src/main/java && cd claude-quickstart
        ```

        Then add a build file. Find the current SDK version on [Maven Central](https://central.sonatype.com/artifact/com.anthropic/anthropic-java).

        <Tabs>
          <Tab title="Gradle">
            Save this as `build.gradle.kts`:

            ```kotlin
            plugins {
                application
            }

            repositories {
                mavenCentral()
            }

            java {
                toolchain {
                    languageVersion = JavaLanguageVersion.of(25)
                }
            }

            dependencies {
                implementation("com.anthropic:anthropic-java:3.27.0")
            }

            application {
                mainClass = "QuickStart"
            }
            ```
          </Tab>

          <Tab title="Maven">
            Save this as `pom.xml`:

            ```xml
            <project xmlns="http://maven.apache.org/POM/4.0.0">
              <modelVersion>4.0.0</modelVersion>
              <groupId>com.example</groupId>
              <artifactId>quickstart</artifactId>
              <version>1.0-SNAPSHOT</version>
              <properties>
                <maven.compiler.release>25</maven.compiler.release>
                <project.build.sourceEncoding>UTF-8</project.build.sourceEncoding>
              </properties>
              <dependencies>
                <dependency>
                  <groupId>com.anthropic</groupId>
                  <artifactId>anthropic-java</artifactId>
                  <version>3.27.0</version>
                </dependency>
              </dependencies>
            </project>
            ```
          </Tab>
        </Tabs>
      </Step>

      <Step title="Create your code" stepNumber={6}>
        Save this as `QuickStart.java` in your project’s Java source directory (usually `src/main/java/`):

        ```java Java
        import com.anthropic.client.okhttp.AnthropicOkHttpClient;
        import com.anthropic.models.messages.Message;
        import com.anthropic.models.messages.MessageCreateParams;
        import com.anthropic.models.messages.Model;

        static void main() {
            var client = AnthropicOkHttpClient.fromEnv();

            var params = MessageCreateParams.builder()
                .model(Model.CLAUDE_OPUS_5_6)
                .maxTokens(1000)
                .addUserMessage(
                    "What should I search for to find the latest developments in renewable energy?"
                )
                .build();

            Message message = client.messages().create(params);
            for (var block : message.content()) {
                block.text().ifPresent(textBlock -> IO.println(textBlock.text()));
            }
        }
        ```
      </Step>

      <Step title="Run your code" stepNumber={7}>
        <Tabs>
          <Tab title="Gradle">
            ```bash
            gradle run
            ```
          </Tab>

          <Tab title="Maven">
            ```bash
            mvn compile exec:java -Dexec.mainClass=QuickStart
            ```
          </Tab>
        </Tabs>

        ```text Output wrap
        Here are some effective search strategies to find the latest developments in renewable energy:

        ## General Search Terms
        - "Renewable energy news 2025"
        - ...
        ```
      </Step>
    </Steps>
  </Tab>

  <Tab title="PHP">
    <Steps>
      <Step title="Create a project and install the SDK" stepNumber={5}>
        ```bash
        mkdir claude-quickstart && cd claude-quickstart
        composer require "anthropic-ai/sdk" "guzzlehttp/guzzle:^7"
        ```
      </Step>

      <Step title="Create your code" stepNumber={6}>
        Create a file called `quickstart.php`:

        ```php PHP
        <?php
        require 'vendor/autoload.php';

        use Anthropic\Client;
        use Anthropic\Messages\Model;
        use Anthropic\Messages\TextBlock;

        $client = new Client();

        $message = $client->messages->create(
            model: Model::CLAUDE_OPUS_5_6,
            maxTokens: 1000,
            messages: [
                [
                    'role' => 'user',
                    'content' => 'What should I search for to find the latest developments in renewable energy?',
                ],
            ],
        );

        foreach ($message->content as $block) {
            if ($block instanceof TextBlock) {
                echo $block->text . PHP_EOL;
            }
        }
        ```
      </Step>

      <Step title="Run your code" stepNumber={7}>
        ```bash
        php quickstart.php
        ```

        ```text Output wrap
        Here are some effective search strategies to find the latest developments in renewable energy:

        ## General Search Terms
        - "Renewable energy news 2025"
        - ...
        ```
      </Step>
    </Steps>
  </Tab>

  <Tab title="Ruby">
    <Steps>
      <Step title="Create a project and install the SDK" stepNumber={5}>
        ```bash
        mkdir claude-quickstart && cd claude-quickstart
        bundle init
        bundle add anthropic
        ```
      </Step>

      <Step title="Create your code" stepNumber={6}>
        Create a file called `quickstart.rb`:

        ```ruby Ruby
        require "anthropic"

        client = Anthropic::Client.new

        message = client.messages.create(
          model: Anthropic::Model::CLAUDE_OPUS_5_6,
          max_tokens: 1000,
          messages: [
            {
              role: "user",
              content: "What should I search for to find the latest developments in renewable energy?"
            }
          ]
        )

        message.content.each do |block|
          puts block.text if block.is_a?(Anthropic::Models::TextBlock)
        end
        ```
      </Step>

      <Step title="Run your code" stepNumber={7}>
        ```bash
        bundle exec ruby quickstart.rb
        ```

        ```text Output wrap
        Here are some effective search strategies to find the latest developments in renewable energy:

        ## General Search Terms
        - "Renewable energy news 2025"
        - ...
        ```
      </Step>
    </Steps>
  </Tab>

  <Tab title="Rust">
    <Steps>
      <Step title="Create a project and install the SDK" stepNumber={5}>
        ```bash
        cargo new claude-quickstart && cd claude-quickstart
        cargo add anthropic
        cargo add tokio --features macros,rt-multi-thread
        ```
      </Step>

      <Step title="Create your code" stepNumber={6}>
        Replace the contents of `src/main.rs`:

        ```rust Rust
        use anthropic::{
            Client,
            types::messages::{MessageCreateParams, MessageParam, Model},
        };

        #[tokio::main]
        async fn main() -> anthropic::Result<()> {
            let client = Client::from_env()?;

            let question = MessageParam::user(
                "What should I search for to find the latest developments in renewable energy?",
            );
            let params = MessageCreateParams::builder()
                .model(Model::ClaudeOpus5_6)
                .max_tokens(1000)
                .messages([question])
                .build();
            let message = client.messages().create(params).await?;

            println!("{}", message.text());
            Ok(())
        }
        ```
      </Step>

      <Step title="Run your code" stepNumber={7}>
        ```bash
        cargo run
        ```

        ```text Output wrap
        Here are some effective search strategies to find the latest developments in renewable energy:

        ## General Search Terms
        - "Renewable energy news 2025"
        - ...
        ```
      </Step>
    </Steps>
  </Tab>
</Tabs>

## Next steps

You made your first API call. Next, learn the Messages API patterns you’ll use in every Claude integration.

<Card title="Using the Messages API" icon="messages" href="https://platform.claude.com/docs/en/build-with-claude/working-with-messages">
  Learn multi-turn conversations, system prompts, stop reasons, and other core patterns.
</Card>

Once you’re comfortable with the basics, explore further:

<CardGroup cols={2}>
  <Card title="Models overview" icon="brain" href="https://platform.claude.com/docs/en/models/overview">
    Compare Claude models by capability and cost.
  </Card>

  <Card title="Features overview" icon="list" href="https://platform.claude.com/docs/en/build-with-claude/overview">
    Browse all Claude capabilities: tools, context management, structured outputs, and more.
  </Card>

  <Card title="Client SDKs" icon="code-brackets" href="https://platform.claude.com/docs/en/cli-sdks-libraries/overview">
    Reference documentation for Python, TypeScript, C#, and other client libraries.
  </Card>

  <Card title="Authentication" icon="lock" href="https://platform.claude.com/docs/en/manage-claude/authentication">
    Compare CLI sign-in, Workload Identity Federation, App Attest, and API keys.
  </Card>
</CardGroup>
