---
title: Get your Claude API key
url: https://platform.claude.com/docs/en/get-api-key
description: Create a Developer API key for the Claude API in the Claude Console, store it safely, and set it in your environment.
---

A Developer API key is a secret that lets your code call Claude. These steps create one in the Claude Console and set it in the `ANTHROPIC_API_KEY` environment variable, which the SDK and the CLI read.

**Is this the key you need?** A Developer API key calls Claude, and an [Admin API key](https://platform.claude.com/docs/en/manage-claude/admin-api-keys) manages an organization. To compare them, see the [two kinds of API key](https://platform.claude.com/docs/en/manage-claude/authentication#api-keys).

**You might not need a key.** To choose a method that doesn’t use one, see [Choose your path](https://platform.claude.com/docs/en/manage-claude/authentication#choose-your-path) on the Authentication page.

## Before you begin

Your role must allow you to create a key. To check which roles can, see [Who can create which key](https://platform.claude.com/docs/en/manage-claude/api-keys#who-can-create-which-key) on the Developer API keys page.

## Create a Developer API key

<Steps>
  <Step title="Sign in to the Claude Console">
    Go to the [Claude Console](https://platform.claude.com/) and sign in or create an account if you don’t have one.
  </Step>

  <Step title="Open the API keys page">
    In the Claude Console, open the [API keys](https://platform.claude.com/keys/api-keys) page (`platform.claude.com/keys/api-keys`).
  </Step>

  <Step title="Create a key">
    Click **Create key**. If the dialog first offers other ways to connect, click **Somewhere else**. Then, name the key and choose its settings:

    * **Expires:** how long the key lasts. You can’t change it later (see [Key expiration](https://platform.claude.com/docs/en/manage-claude/api-keys#key-expiration) on the Developer API keys page).

    * **Linked account:** who the key acts as (see [Key types](https://platform.claude.com/docs/en/manage-claude/api-keys#key-types) on the Developer API keys page):

      * Your name, marked **(you)**, for a personal key.
      * A service account, for a service account key. Only organization admins can pick one.
      * **Not linked**, for a legacy workspace key. Don’t use it for new integrations.

    * **Scope:** the workspace the key works in. If the key needs several workspaces, choose **Organization**. With that choice, each Claude API request must name a workspace in the `anthropic-workspace-id` header (see [Select a workspace](https://platform.claude.com/docs/en/manage-claude/api-keys#select-a-workspace) on the Developer API keys page).
  </Step>

  <Step title="Copy and store the key">
    The Console shows the full key only once. Copy it and store it somewhere safe, such as a secrets manager. If you lose it, create a new key.
  </Step>
</Steps>

If the **Create key** button is missing or disabled, your role might not allow it, or an organization admin might have turned off key creation. To find out why and what to do, see [Who can create which key](https://platform.claude.com/docs/en/manage-claude/api-keys#who-can-create-which-key) on the Developer API keys page.

These steps are for the Claude API. If you use Claude through a [cloud platform](https://platform.claude.com/docs/en/api/overview#claude-api-vs-cloud-platforms), follow that platform’s authentication steps instead.

## Use your Developer API key

Set the key as an environment variable for your current shell session:

```bash
export ANTHROPIC_API_KEY="sk-ant-..."
```

The SDK and the CLI read `ANTHROPIC_API_KEY` automatically. To set it for every new shell or on Windows, see [API key](https://platform.claude.com/docs/en/cli-sdks-libraries/cli/authentication#api-key) on the CLI authentication options page.

To run the docs’ cURL samples with your key, see [Run the docs’ samples with a key](https://platform.claude.com/docs/en/manage-claude/api-keys#run-the-docs-samples-with-a-key) on the Developer API keys page.

For key types, expiration, and key management with the Admin API, see [Developer API keys](https://platform.claude.com/docs/en/manage-claude/api-keys).

## Next steps

<CardGroup cols={2}>
  <Card title="Get started with Claude" icon="code" href="https://platform.claude.com/docs/en/get-started">
    Make your first request to Claude.
  </Card>
</CardGroup>
