---
title: API usage primer for Claude
url: https://platform.claude.com/docs/en/claude_api_primer
description: The basics of the Claude API on one page, written for Claude and other agents.
---

This page gives Claude, or any other agent that writes code against the Claude API, the basics in one place. It covers model IDs, Messages API requests with text and images, thinking, tool use and its errors, JSON output, and streaming. The instructions on this page are for whoever sends the request, and “Claude” is the model that answers it.

For the rest, see the [Messages API reference](https://platform.claude.com/docs/en/api/messages/create) and the guides that each section links to.

## Models

| Role | Model and ID |
| ----- | ----- |
| Recommended default for most work, including complex agentic coding | Claude Opus 5.6 (`claude-opus-5-6`) |
| Step up for the hardest long-running agentic and research tasks, at 2x Claude Opus 5.6 pricing | Claude Fable 5.2 (`claude-fable-5-2`) |
| For tasks that need both speed and intelligence | Claude Sonnet 5.6 (`claude-sonnet-5-6`) |
| For fast, cost-effective tasks | Claude Haiku 5.5 (`claude-haiku-5-5`) |
| Previous Opus model | Claude Opus 5.5 (`claude-opus-5-5`) |
| Previous Sonnet model | Claude Sonnet 5.5 (`claude-sonnet-5-5`) |
| Previous Haiku model | Claude Haiku 4.5 (`claude-haiku-4-5-20251001`) |

Of these models, only Claude Opus 5.6 and Claude Fable 5.2 require 30-day data retention. Some organizations qualify to use them with zero data retention (ZDR) instead. If you have a ZDR arrangement or use a cloud platform, check the [model-specific data retention requirements](https://platform.claude.com/docs/en/manage-claude/api-and-data-retention#model-specific-data-retention-requirements) first. The Claude API returns a 400 error if your configuration doesn’t meet them.

## Calling the API

### Basic request and response

<CodeGroup exclude="shell:cURL, typescript, csharp, go, java, php, ruby">
  ```bash CLI
  ant messages create \
    --model claude-opus-5-6 \
    --max-tokens 1024 \
    --message '{"role": "user", "content": "Hello, Claude"}'
  ```

  ```python Python
  import anthropic

  message = anthropic.Anthropic().messages.create(
      model="claude-opus-5-6",
      max_tokens=1024,
      messages=[{"role": "user", "content": "Hello, Claude"}],
  )
  print(message)
  ```
</CodeGroup>

```json Output
{
  "id": "msg_01XFDUDYJgAACzvnptvVoYEL",
  "type": "message",
  "role": "assistant",
  "content": [
    {
      "type": "text",
      "text": "Hello!"
    }
  ],
  "model": "claude-opus-5-6",
  "stop_reason": "end_turn",
  "stop_sequence": null,
  "usage": {
    "input_tokens": 12,
    "output_tokens": 6
  }
}
```

### Multiple conversational turns

By default, the Messages API is stateless, so you send the full conversation history with each request. To continue a conversation, add two messages to `messages`:

1. An `assistant` message with the response’s `content` array, unchanged. During tool use, its `thinking` and `tool_use` blocks must go back as they came.
2. The next `user` message.

You can also write `assistant` messages yourself, as the following example does. If you put one last in `messages`, it [prefills Claude’s response](https://platform.claude.com/docs/en/claude_api_primer#putting-words-in-claudes-mouth). In a request, `content` can be a string or an array of blocks.

<CodeGroup exclude="shell:cURL, typescript, csharp, go, java, php, ruby">
  ```bash CLI
  ant messages create <<'YAML'
  model: claude-opus-5-6
  max_tokens: 1024
  messages:
    - role: user
      content: Hello, Claude
    - role: assistant
      content: Hello!
    - role: user
      content: Can you describe LLMs to me?
  YAML
  ```

  ```python Python
  import anthropic

  message = anthropic.Anthropic().messages.create(
      model="claude-opus-5-6",
      max_tokens=1024,
      messages=[
          {"role": "user", "content": "Hello, Claude"},
          {"role": "assistant", "content": "Hello!"},
          {"role": "user", "content": "Can you describe LLMs to me?"},
      ],
  )
  print(message)
  ```
</CodeGroup>

After you send a request, keep its `system`, `tools`, and messages unchanged for the rest of the conversation. Otherwise, sending `thinking` blocks back to a [model with preserved thinking](https://platform.claude.com/docs/en/build-with-claude/preserved-thinking/prefix-checks#outcomes) can return a 400 error.

With [message threads](https://platform.claude.com/docs/en/build-with-claude/message-threads), in beta, the API can keep the conversation so that each later request sends only the new messages. A thread is best-effort and short-lived. Plan for it to expire 5 minutes after the last response that the API stored. The API deletes every thread no more than 1 hour after its last use. Keep your own copy of the conversation. If a later request returns a 404 error with `error.details.error_code` set to `thread_not_found`, send the full conversation again and start a new thread.

### Prefilling Claude’s response

A prefill is text that you write in an `assistant` message and put last in `messages`. An `assistant` message anywhere else in `messages` isn’t a prefill. Claude continues the prefilled text, and the response holds only the continuation.

Use a prefill to set how a response starts, for example, to start it in a fixed format or to skip a preamble.

Whether the API accepts a prefill depends on the model:

* **Claude 4.5 and earlier models:** The API accepts a prefill unless the model is retired on the platform that you use. All requests to a retired model fail. To check a model’s status, see [Model deprecations](https://platform.claude.com/docs/en/about-claude/model-deprecations).
* **All other models:** The API returns a 400 error (see the [Prefill not supported](https://platform.claude.com/docs/en/api/errors#prefill-not-supported) section of the Claude API errors page). Use one of the [alternatives to a prefill](https://platform.claude.com/docs/en/claude_api_primer#alternatives-to-a-prefill) instead.

Claude Opus 4.5 is deprecated on [Anthropic-operated platforms](https://platform.claude.com/docs/en/about-claude/model-deprecations#overview). Claude Sonnet 4.5 is retired on the same platforms. For retirement dates and recommended replacements, see [Deprecation history](https://platform.claude.com/docs/en/about-claude/model-deprecations#deprecation-history) on the Model deprecations page. [Partner-operated platforms](https://platform.claude.com/docs/en/about-claude/model-deprecations#overview) set their own retirement schedules.

The recommended replacements for Claude Opus 4.5 and Claude Sonnet 4.5 don’t accept a prefill.

The following example runs on Claude Opus 4.5 and sets the format of a multiple-choice answer. The prefill, `The answer is (`, ends right before the answer’s letter so that Claude writes the letter first. Because the answer is one letter, the example also sets `max_tokens` to `1`. For a longer answer, set a higher `max_tokens`.

<CodeGroup exclude="shell:cURL, typescript, csharp, go, java, php, ruby">
  ```bash CLI
  ant messages create \
    --model claude-opus-4-5-20251101 \
    --max-tokens 1 \
    --message '{role: user, content: "What is Latin for ant? (A) Apoidea, (B) Rhopalocera, (C) Formicidae"}' \
    --message '{role: assistant, content: "The answer is ("}'
  ```

  ```python Python
  import anthropic

  message = anthropic.Anthropic().messages.create(
      model="claude-opus-4-5-20251101",
      max_tokens=1,
      messages=[
          {
              "role": "user",
              "content": "What is Latin for ant? (A) Apoidea, (B) Rhopalocera, (C) Formicidae",
          },
          {"role": "assistant", "content": "The answer is ("},
      ],
  )
  print(message)
  ```
</CodeGroup>

```json Output
{
  "id": "msg_01Q8Faay6S7QPTvEUUQARt7h",
  "type": "message",
  "role": "assistant",
  "content": [
    {
      "type": "text",
      "text": "C"
    }
  ],
  "model": "claude-opus-4-5-20251101",
  "stop_reason": "max_tokens",
  "stop_sequence": null,
  "usage": {
    "input_tokens": 42,
    "output_tokens": 1
  }
}
```

Note two fields in this response:

* **`text`:** The value is `C`. It holds only the continuation, not the prefill.
* **`stop_reason`:** The value is `max_tokens` because the example ends the response after one token.

To get the full text, `The answer is (C`, join the prefill and the `text` value in your code.

On Claude 4.5 and earlier models, these limits apply to a prefill:

* **Whitespace:** If the prefill ends with whitespace, the API returns a 400 error.
* **Structured outputs:** If the request also sets `output_config.format`, the API returns a 400 error (see the [Feature compatibility](https://platform.claude.com/docs/en/build-with-claude/structured-outputs#feature-compatibility) section of the Structured outputs page).
* **[Extended thinking](https://platform.claude.com/docs/en/build-with-claude/extended-thinking):** If the request also sets `thinking.type` to `enabled`, the prefill causes no error. The API treats thinking as off, so the response has no `thinking` block.

The `message` in each 400 error says what caused it.

#### Alternatives to a prefill

In place of a prefill, end `messages` with a `user` message. Then, choose an approach by what you want from the response:

* **JSON that follows a schema:** Use [structured outputs](https://platform.claude.com/docs/en/build-with-claude/structured-outputs), which make the response follow the schema. With an `enum` in the schema, they also limit a value to fixed options, apart from [capitalization on Claude 5.5 and earlier models](https://platform.claude.com/docs/en/build-with-claude/structured-outputs/earlier-models#enum-value-casing).
* **Another output format:** Describe the format in the system prompt, which is the request’s [`system` field](https://platform.claude.com/docs/en/api/messages/create#create.system).
* **No preamble:** Ask in the system prompt for a direct answer.
* **A continuation, fewer refusals, or a consistent role:** See the [Migrating away from prefilled responses](https://platform.claude.com/docs/en/build-with-claude/prompt-engineering/claude-prompting-best-practices#migrating-away-from-prefilled-responses) section of the Prompting best practices page.

Unlike a prefill, a system prompt instruction doesn’t guarantee how the response starts, so check the response’s text in your code.

To move the multiple-choice example to a model that doesn’t accept a prefill, follow these steps:

1. Change the model and remove the `assistant` message.
2. Ask in the system prompt for only the answer’s letter.
3. Set `max_tokens` high enough for the whole response. On [models where thinking is always on or on by default](https://platform.claude.com/docs/en/claude_api_primer#thinking), thinking tokens also count toward `max_tokens`.
4. Read the letter from the response’s `text` block. This block can follow a `thinking` block. Don’t join the letter to the prefill.

For these steps as a request in code, see [Using the Messages API](https://platform.claude.com/docs/en/build-with-claude/working-with-messages#alternatives-to-a-prefill).

### Vision

Claude can read both text and images in requests. Both `base64` and `url` source types are supported for images, along with the `image/jpeg`, `image/png`, `image/gif`, and `image/webp` media types.

<CodeGroup exclude="shell:cURL, typescript, csharp, go, java, php, ruby">
  ```bash CLI
  # Option 1: base64-encoded image (@ prefix auto-encodes binary files as base64)
  curl -sSo vision-example.jpg \
    https://platform.claude.com/docs/images/vision-example.jpg

  ant messages create <<'YAML'
  model: claude-opus-5-6
  max_tokens: 1024
  messages:
    - role: user
      content:
        - type: image
          source:
            type: base64
            media_type: image/jpeg
            data: "@./vision-example.jpg"
        - type: text
          text: What is in the above image?
  YAML

  # Option 2: URL-referenced image
  ant messages create <<'YAML'
  model: claude-opus-5-6
  max_tokens: 1024
  messages:
    - role: user
      content:
        - type: image
          source:
            type: url
            url: https://platform.claude.com/docs/images/vision-example.jpg
        - type: text
          text: What is in the above image?
  YAML
  ```

  ```python Python
  import anthropic
  import base64
  import httpx2

  # Option 1: base64-encoded image
  image_url = "https://platform.claude.com/docs/images/vision-example.jpg"
  image_media_type = "image/jpeg"
  image_data = base64.standard_b64encode(httpx2.get(image_url).content).decode("utf-8")

  message = anthropic.Anthropic().messages.create(
      model="claude-opus-5-6",
      max_tokens=1024,
      messages=[
          {
              "role": "user",
              "content": [
                  {
                      "type": "image",
                      "source": {
                          "type": "base64",
                          "media_type": image_media_type,
                          "data": image_data,
                      },
                  },
                  {"type": "text", "text": "What is in the above image?"},
              ],
          }
      ],
  )
  print(next(block.text for block in message.content if block.type == "text"))

  # Option 2: URL-referenced image
  message_from_url = anthropic.Anthropic().messages.create(
      model="claude-opus-5-6",
      max_tokens=1024,
      messages=[
          {
              "role": "user",
              "content": [
                  {
                      "type": "image",
                      "source": {
                          "type": "url",
                          "url": "https://platform.claude.com/docs/images/vision-example.jpg",
                      },
                  },
                  {"type": "text", "text": "What is in the above image?"},
              ],
          }
      ],
  )
  print(next(block.text for block in message_from_url.content if block.type == "text"))
  ```
</CodeGroup>

## Thinking

Thinking can help Claude with very hard tasks. With [adaptive thinking](https://platform.claude.com/docs/en/build-with-claude/thinking) (`thinking: {"type": "adaptive"}`), Claude determines when and how much to think.

In this mode, you steer thinking depth with the [`effort` parameter](https://platform.claude.com/docs/en/build-with-claude/effort), not a token budget. Set it in `output_config`, for example, `output_config: {"effort": "medium"}`. From least to most thinking, the levels are `low`, `medium`, `high`, `xhigh`, and `max`. The Effort page lists the [models that support `max` and `xhigh`](https://platform.claude.com/docs/en/build-with-claude/effort#models-that-support-max-and-xhigh).

Depending on the model, thinking is always on, on by default, or off by default.

**Always on:** The following models use adaptive thinking, and you can’t turn it off:

* Claude Fable 5.2 (`claude-fable-5-2`)
* Claude Mythos 5.2 (`claude-mythos-5-2`)
* Claude Opus 5.6 (`claude-opus-5-6`)
* Claude Opus 5.5 (`claude-opus-5-5`)
* Claude Sonnet 5.6 (`claude-sonnet-5-6`)
* Claude Fable 5.1 (`claude-fable-5-1`)
* Claude Mythos 5.1 (`claude-mythos-5-1`)
* Claude Fable 5 (`claude-fable-5`)
* Claude Mythos 5 (`claude-mythos-5`)

**On by default:** The following models use adaptive thinking when you omit the `thinking` parameter:

* Claude Sonnet 5.5 (`claude-sonnet-5-5`): To turn off up-front thinking, which comes ahead of the response, send `thinking: {"type": "between_tools"}` at `high` effort or below. The `between_tools` type takes no other field. The `disabled` type returns a 400 error.
* Claude Haiku 5.5 (`claude-haiku-5-5`) and Claude Opus 5 (`claude-opus-5`): To turn off thinking, send `thinking: {"type": "disabled"}` at `high` effort or below.
* Claude Sonnet 5 (`claude-sonnet-5`): To turn off thinking, send `thinking: {"type": "disabled"}`.

**Off by default:** The following models think only when you set `thinking`:

* Claude Opus 4.8 (`claude-opus-4-8`) and Claude Opus 4.7 (`claude-opus-4-7`): adaptive thinking only
* Claude Opus 4.6 (`claude-opus-4-6`) and Claude Sonnet 4.6 (`claude-sonnet-4-6`): adaptive thinking or legacy [manual extended thinking](https://platform.claude.com/docs/en/claude_api_primer#how-thinking-works)
* Claude Opus 4.5 (`claude-opus-4-5-20251101`, [deprecated on Anthropic-operated platforms](https://platform.claude.com/docs/en/about-claude/model-deprecations#overview)): manual extended thinking only
* Claude Sonnet 4.5 (retired, except on [Amazon Bedrock (`bedrock-runtime`)](https://platform.claude.com/docs/en/build-with-claude/claude-on-amazon-bedrock-legacy#api-model-ids)): manual extended thinking only
* Claude Haiku 4.5 (`claude-haiku-4-5-20251001`): manual extended thinking only

For what each model, including Claude Mythos Preview, does with each `thinking` value, see [Thinking types by model](https://platform.claude.com/docs/en/build-with-claude/thinking/reference/configuration#thinking-types-by-model) in Thinking configuration.

<Note>
  On Claude 4.7 and later models, manual extended thinking (`type: enabled` with a `budget_tokens` value) is not supported and returns a 400 error. Use [adaptive thinking](https://platform.claude.com/docs/en/build-with-claude/thinking) (`type: adaptive`) instead.
</Note>

### How thinking works

When thinking is on, the API response can include `thinking` content blocks before its `text` content blocks. With adaptive thinking, Claude can skip thinking for a request that doesn’t need it, and the response then has no `thinking` block. So select blocks by `type`, not by position.

The `display` field of the `thinking` parameter sets what each `thinking` block returns. You can set it with `type: "adaptive"` or `type: "enabled"`:

* `"summarized"`: The block’s `thinking` field holds a summary of the thinking. This is the default on Claude 4.6 and earlier models.
* `"omitted"`: The block’s `thinking` field is empty. This is the default on Claude 4.7 and later models and Claude Mythos Preview. Even when the field is empty, pass the block back.

The following example sets `display: "summarized"`.

<CodeGroup exclude="shell:cURL, typescript, csharp, go, java, php, ruby">
  ```bash CLI
  ant messages create <<'YAML'
  model: claude-opus-5-6
  max_tokens: 16000
  thinking:
    type: adaptive
    display: summarized
  messages:
    - role: user
      content: Plan a no-downtime move of a 2 TB orders table.
  YAML
  ```

  ```python Python
  import anthropic

  client = anthropic.Anthropic()

  response = client.messages.create(
      model="claude-opus-5-6",
      max_tokens=16000,
      thinking={"type": "adaptive", "display": "summarized"},
      messages=[
          {
              "role": "user",
              "content": "Plan a no-downtime move of a 2 TB orders table.",
          }
      ],
  )

  # The response contains summarized thinking blocks and text blocks
  for block in response.content:
      match block.type:
          case "thinking":
              print(f"\nThinking summary: {block.thinking}")
          case "text":
              print(f"\nResponse: {block.text}")
  ```
</CodeGroup>

Manual extended thinking (`thinking: {"type": "enabled", "budget_tokens": N}`) is the legacy mechanism. `budget_tokens` sets a target for how many tokens Claude uses for thinking, not a strict cap:

* The budget applies to the full thinking, not to the summary that the response returns.
* `budget_tokens` must be less than `max_tokens`, which leaves room for the response, unless you use [interleaved thinking](https://platform.claude.com/docs/en/claude_api_primer#interleaved-thinking).

## Thinking with tool use

You can use thinking alongside tool use, which lets Claude reason through tool selection and results processing.

Important limitations:

1. **Tool choice limitation:** With manual extended thinking (`thinking: {"type": "enabled"}`), only `tool_choice: {"type": "auto"}` (default) or `tool_choice: {"type": "none"}` is supported. Adaptive thinking accepts forced tool use, except on the models listed under [Forcing tool use](https://platform.claude.com/docs/en/claude_api_primer#forcing-tool-use). Where it’s accepted, a forced tool call skips thinking: the response starts with the tool call and has no `thinking` block.
2. **Preserving thinking blocks:** During tool use, you must pass `thinking` blocks back to the API for the last assistant message.

### Preserving thinking blocks

To preserve any `thinking` blocks, send the response’s whole `content` array back with the tool result:

<CodeGroup exclude="shell:cURL, shell:CLI, typescript, csharp, go, java, php, ruby">
  ```python Python
  import anthropic

  client = anthropic.Anthropic()

  weather_tool = {
      "name": "get_weather",
      "description": "Get the current weather for a location.",
      "input_schema": {
          "type": "object",
          "properties": {"location": {"type": "string", "description": "The city name."}},
          "required": ["location"],
      },
  }

  weather_data = {"temperature": 72}

  # First request: Claude calls the tool, and might think first
  response = client.messages.create(
      model="claude-opus-5-6",
      max_tokens=16000,
      thinking={"type": "adaptive", "display": "summarized"},
      tools=[weather_tool],
      messages=[{"role": "user", "content": "What's the weather in Paris?"}],
  )

  tool_results = [
      {
          "type": "tool_result",
          "tool_use_id": block.id,
          "content": f"Current temperature: {weather_data['temperature']}°F",
      }
      for block in response.content
      if block.type == "tool_use"
  ]

  # Second request: send the response back with the tool results
  continuation = client.messages.create(
      model="claude-opus-5-6",
      max_tokens=16000,
      thinking={"type": "adaptive", "display": "summarized"},
      tools=[weather_tool],
      messages=[
          {"role": "user", "content": "What's the weather in Paris?"},
          # Pass the content back unchanged, including any thinking blocks
          {"role": "assistant", "content": response.content},
          {"role": "user", "content": tool_results},
      ],
  )

  for block in continuation.content:
      if block.type == "text":
          print(block.text)
  ```
</CodeGroup>

### Interleaved thinking

Interleaved thinking lets Claude think between tool calls and reason about each tool result before the next step.

With [adaptive thinking](https://platform.claude.com/docs/en/build-with-claude/thinking), interleaved thinking is automatic. On Claude Opus 4.6, only adaptive thinking interleaves.

With manual extended thinking, add the `interleaved-thinking-2025-05-14` [beta header](https://platform.claude.com/docs/en/api/beta-headers) to your request. This works on Claude Sonnet 4.6, Claude Opus 4.5, Claude Sonnet 4.5, and Claude Haiku 4.5. On Claude Sonnet 4.6, the header is deprecated. The following example sends the header:

<CodeGroup exclude="shell:cURL, typescript, csharp, go, java, php, ruby">
  ```bash CLI
  ant beta:messages create --beta interleaved-thinking-2025-05-14 <<'YAML'
  model: claude-sonnet-4-6
  max_tokens: 16000
  thinking:
    type: enabled
    budget_tokens: 10000
  tools:
    - name: calculator
      description: Perform arithmetic calculations.
      input_schema:
        type: object
        properties:
          expression:
            type: string
            description: The math expression to evaluate.
        required:
          - expression
    - name: database_query
      description: Query the product database.
      input_schema:
        type: object
        properties:
          query:
            type: string
            description: The database query.
        required:
          - query
  messages:
    - role: user
      content: "What's the total revenue if we sold 150 units of product A at $50 each?"
  YAML
  ```

  ```python Python
  import anthropic

  client = anthropic.Anthropic()

  calculator_tool = {
      "name": "calculator",
      "description": "Perform arithmetic calculations.",
      "input_schema": {
          "type": "object",
          "properties": {
              "expression": {
                  "type": "string",
                  "description": "The math expression to evaluate.",
              }
          },
          "required": ["expression"],
      },
  }

  database_tool = {
      "name": "database_query",
      "description": "Query the product database.",
      "input_schema": {
          "type": "object",
          "properties": {
              "query": {"type": "string", "description": "The database query."}
          },
          "required": ["query"],
      },
  }

  response = client.beta.messages.create(
      model="claude-sonnet-4-6",
      max_tokens=16000,
      thinking={"type": "enabled", "budget_tokens": 10000},
      tools=[calculator_tool, database_tool],
      messages=[
          {
              "role": "user",
              "content": "What's the total revenue if we sold 150 units of product A at $50 each?",
          }
      ],
      betas=["interleaved-thinking-2025-05-14"],
  )

  for block in response.content:
      match block.type:
          case "thinking":
              print(f"Thinking: {block.thinking}")
          case "tool_use":
              print(f"Tool call: {block.name}({block.input})")
          case "text":
              print(f"Response: {block.text}")
  ```
</CodeGroup>

With interleaved thinking, `budget_tokens` can exceed `max_tokens`, because the budget covers all thinking blocks within one assistant turn (a whole tool-use loop).

## Tool use

### Specifying client tools

Client tools are specified in the `tools` top-level parameter of the API request. Each tool definition includes:

| Parameter | Description |
| ----- | ----- |
| `name` | The name of the tool. Must match the regex `^[a-zA-Z0-9_-]{1,128}$`. |
| `description` | A detailed plain text description of what the tool does, when it should be used, and how it behaves. |
| `input_schema` | A [JSON Schema](https://json-schema.org/) object defining the expected parameters for the tool. |

```json
{
  "name": "get_weather",
  "description": "Get the current weather in a given location",
  "input_schema": {
    "type": "object",
    "properties": {
      "location": {
        "type": "string",
        "description": "The city and state, e.g. San Francisco, CA"
      },
      "unit": {
        "type": "string",
        "enum": ["celsius", "fahrenheit"],
        "description": "The unit of temperature, either 'celsius' or 'fahrenheit'"
      }
    },
    "required": ["location"]
  }
}
```

### Best practices for tool definitions

**Provide extremely detailed descriptions.** This is the most important factor in tool performance. Your descriptions should explain every detail about the tool, including:

* What the tool does
* When it should be used (and when it shouldn’t)
* What each parameter means and how it affects the tool’s behavior
* Any important caveats or limitations

Example of a good tool description:

```json
{
  "name": "get_stock_price",
  "description": "Retrieves the current stock price for a given ticker symbol. The ticker symbol must be a valid symbol for a publicly traded company on a major US stock exchange like NYSE or NASDAQ. The tool will return the latest trade price in USD. It should be used when the user asks about the current or most recent price of a specific stock. It will not provide any other information about the stock or company.",
  "input_schema": {
    "type": "object",
    "properties": {
      "ticker": {
        "type": "string",
        "description": "The stock ticker symbol, e.g. AAPL for Apple Inc."
      }
    },
    "required": ["ticker"]
  }
}
```

**Consider using `input_examples` for complex tools.** For tools with nested objects, optional parameters, or format-sensitive inputs, add an `input_examples` field to the tool definition. It takes an array of example input objects, each valid against the tool’s `input_schema`. See the [Providing tool use examples](https://platform.claude.com/docs/en/agents-and-tools/tool-use/define-tools#providing-tool-use-examples) section of the Define tools page.

## Controlling Claude’s output

### Forcing tool use

The `tool_choice` parameter controls whether Claude calls a tool. It has four types:

* `auto` (default) lets Claude determine whether to call a tool.
* `any` forces a call to one of the provided tools.
* `tool` forces a call to the tool that you name.
* `none` prevents tool calls.

The following models don’t accept forced calls, so `any` and `tool` return a 400 error:

* Claude Fable 5.2 and Claude Fable 5.1
* Claude Mythos 5.2 and Claude Mythos 5.1
* Claude Opus 5.6 and Claude Opus 5.5
* Claude Sonnet 5.6 and Claude Sonnet 5.5

On these models, leave `tool_choice` at `auto` and say in the prompt when to use the tool. Claude might still answer without calling it, so check the response for a `tool_use` block. To make each completed call match the tool’s `input_schema`, turn on [strict tool use](https://platform.claude.com/docs/en/agents-and-tools/tool-use/strict-tool-use) with `"strict": true` in the tool definition.

On a model that accepts forced calls, such as Claude Haiku 5.5, the following value forces a call to `get_weather`:

```json
{
  "tool_choice": { "type": "tool", "name": "get_weather" }
}
```

With manual extended thinking, you can’t force a call on any model (see [Thinking with tool use](https://platform.claude.com/docs/en/claude_api_primer#thinking-with-tool-use)). Use `auto`, and say in the prompt when to use the tool.

### JSON output

To get a response that follows a JSON schema, use [structured outputs](https://platform.claude.com/docs/en/build-with-claude/structured-outputs). Send the schema in `output_config.format`:

```json
{
  "output_config": {
    "format": {
      "type": "json_schema",
      "schema": {
        "type": "object",
        "properties": { "city": { "type": "string" } },
        "required": ["city"],
        "additionalProperties": false
      }
    }
  }
}
```

When `stop_reason` is `end_turn`, read the JSON from the response’s last `text` block. With another stop reason, the [JSON can be missing or incomplete](https://platform.claude.com/docs/en/build-with-claude/structured-outputs/troubleshooting).

### Parallel tool use

By default, Claude might call several tools in one response, which then has several `tool_use` blocks. To turn off parallel tool use, set `disable_parallel_tool_use: true` inside `tool_choice`. With the `auto` type, Claude then calls at most one tool in each response:

```json
{
  "tool_choice": { "type": "auto", "disable_parallel_tool_use": true }
}
```

## Handling tool use and tool result content blocks

### Handling results from client tools

The response has a `stop_reason` of `tool_use` and one or more `tool_use` content blocks that include:

* `id`: A unique identifier for this particular tool use block
* `name`: The name of the tool being used
* `input`: An object containing the input being passed to the tool

```json
{
  "role": "assistant",
  "content": [
    {
      "type": "tool_use",
      "id": "toolu_01A09q90qw90lq917835lq9",
      "name": "get_weather",
      "input": { "location": "San Francisco, CA" }
    }
  ]
}
```

When you receive a tool use response, you should:

1. Extract the `name`, `id`, and `input` from the `tool_use` block.

2. Run the actual tool in your code base corresponding to that tool name.

3. Continue the conversation in a new request. Add two messages to `messages`:

   1. An `assistant` message with the response’s `content`, unchanged.
   2. A `user` message with a `tool_result` for each `tool_use` block.

The `user` message looks like this:

```json
{
  "role": "user",
  "content": [
    {
      "type": "tool_result",
      "tool_use_id": "toolu_01A09q90qw90lq917835lq9",
      "content": "15 degrees"
    }
  ]
}
```

### Handling the `max_tokens` stop reason

If Claude’s response is cut off because it hits the `max_tokens` limit during tool use, retry the request with a higher `max_tokens` value.

### Handling the `pause_turn` stop reason

When you use server tools such as web search, the API might return a `pause_turn` stop reason. Continue the conversation by passing the paused response back as-is in a subsequent request.

## Troubleshooting errors

### Tool execution error

If the tool itself throws an error during execution, return the error message with `"is_error": true`:

```json
{
  "role": "user",
  "content": [
    {
      "type": "tool_result",
      "tool_use_id": "toolu_01A09q90qw90lq917835lq9",
      "content": "ConnectionError: the weather service API is not available (HTTP 500)",
      "is_error": true
    }
  ]
}
```

### Invalid tool call

If your code finds an invalid tool call (for example, one missing a required parameter), return a `tool_result` that states the error, with `"is_error": true`. Claude can then try the call again with corrections.

An invalid call usually means that Claude didn’t have enough information to use the tool. During development, give your tool definitions more detailed `description` values. To make each completed call match the tool’s `input_schema`, turn on [strict tool use](https://platform.claude.com/docs/en/agents-and-tools/tool-use/strict-tool-use) with `"strict": true` in the tool definition.

## Streaming messages

When creating a Message, you can set `"stream": true` to incrementally stream the response using server-sent events (SSE).

### Streaming with SDKs

<CodeGroup exclude="shell:cURL, typescript, csharp, go, java, php, ruby">
  ```bash CLI
  ant messages create --stream \
    --model claude-opus-5-6 \
    --max-tokens 1024 \
    --message '{role: user, content: "Hello"}'
  ```

  ```python Python
  import anthropic

  client = anthropic.Anthropic()

  with client.messages.stream(
      max_tokens=1024,
      messages=[{"role": "user", "content": "Hello"}],
      model="claude-opus-5-6",
  ) as stream:
      for text in stream.text_stream:
          print(text, end="", flush=True)
  ```
</CodeGroup>

### Event types

Each server-sent event includes a named event type and associated JSON data. Each stream uses the following event flow:

1. `message_start`: contains a `Message` object with empty `content`.
2. A series of content blocks, each with `content_block_start`, one or more `content_block_delta` events, and `content_block_stop`.
3. One or more `message_delta` events, indicating top-level changes to the final `Message` object.
4. A final `message_stop` event.

**Warning:** The token counts shown in the `usage` field of the `message_delta` event are *cumulative*.

### Content block delta types

#### Text delta

```json
{
  "type": "content_block_delta",
  "index": 0,
  "delta": { "type": "text_delta", "text": "Hello frien" }
}
```

#### Input JSON delta

For `tool_use` content blocks, deltas are *partial JSON strings*:

```json
{"type": "content_block_delta","index": 1,"delta": {"type": "input_json_delta","partial_json": "{\"location\": \"San Fra"}}
```

#### Thinking delta

With `display: "summarized"`, `thinking_delta` events carry a summary of the thinking, as in the following example. With `display: "omitted"`, each `thinking` block streams one or more of these events, all with an empty `thinking` string.

```json
{
  "type": "content_block_delta",
  "index": 0,
  "delta": {
    "type": "thinking_delta",
    "thinking": "Let me solve this step by step..."
  }
}
```

With either `display` value, the block’s last delta is a `signature_delta`. Keep its `signature` with the block.

On Claude Opus 5.6 and Claude Sonnet 5.6, [summaries don’t stream](https://platform.claude.com/docs/en/build-with-claude/thinking/reference/blocks#summaries-that-dont-stream) while Claude thinks. A block’s summary, if it gets one, arrives after its thinking ends. Until then, count empty `thinking_delta` events as progress so that your client doesn’t time out.

### Example event stream

The following events stream a short text response:

```sse
event: message_start
data: {"type": "message_start", "message": {"id": "msg_1nZdL29xx5MUA1yADyHTEsnR8uuvGzszyY", "type": "message", "role": "assistant", "content": [], "model": "claude-opus-5-6", "stop_reason": null, "stop_sequence": null, "usage": {"input_tokens": 25, "output_tokens": 1}}}

event: content_block_start
data: {"type": "content_block_start", "index": 0, "content_block": {"type": "text", "text": ""}}

event: content_block_delta
data: {"type": "content_block_delta", "index": 0, "delta": {"type": "text_delta", "text": "Hello"}}

event: content_block_delta
data: {"type": "content_block_delta", "index": 0, "delta": {"type": "text_delta", "text": "!"}}

event: content_block_stop
data: {"type": "content_block_stop", "index": 0}

event: message_delta
data: {"type": "message_delta", "delta": {"stop_reason": "end_turn", "stop_sequence":null}, "usage": {"output_tokens": 15}}

event: message_stop
data: {"type": "message_stop"}
```